Loading

Applying AI Fluency to learning materials and assignments

Lesson 425 min
In this lessonBy the end, you’ll be able to
  • Build teaching materials with an AI assistant applying the 4D framework
  • Leverage established context for coherent material development
  • Apply systematic quality control through Discernment
  • Build materials that work together as an integrated learning experience

Applying AI Fluency to learning materials and assignments

Loading

Applying AI Fluency to learning materials and assignments · 10 min

SummaryTranscript

This video explores using AI Fluency to create the materials students actually work with—from lecture slides to assessments. We demonstrate how the context built in previous lessons makes material creation more coherent and effective. The video shows how to apply all 4Ds to material creation: Delegation involves understanding what materials you need and why, drawing on your problem awareness and platform understanding. Description leverages your established context while adding specific requirements for each material. The Description-Discernment loop becomes a powerful refinement tool—not just accepting or rejecting AI suggestions but explaining why they work or don't for your specific students. Diligence encompasses protecting sensitive data, verifying accuracy, checking for bias, and creating transparency about AI's role. We address the challenge of maintaining academic integrity when students also have access to AI, emphasizing that fluency helps us design assessments that promote authentic learning. The video concludes by noting that while this approach saves time, the real transformation is in quality—materials that build coherently, align with objectives, and embody your pedagogical vision.

Key takeaways

  • Established context makes each new workflow better than starting fresh
  • The Description-Discernment loop refines materials through meaningful iteration
  • Different materials require different delegation strategies
  • Focus on coherence and quality, not just efficiency

Exercises

Creating Learning Materials

Estimated time: 50 minutes.

Continue your course (re)design conversation from lesson 2, or output a summary of that conversation to use as input for a new one. You can also share this course's video transcripts with your AI partner (see Lesson resources).

Building on this context, create one or more of these learning materials.

Option 1: Lecture Slide Deck

Setting up the task:

  • Share your course context and reference the specific topic
  • Explain your presentation style and classroom dynamics
  • Discuss what the slides should accomplish vs. what you'll provide verbally
  • Indicate any visual preferences or institutional templates

Creating and refining:

  • Ask for an initial slide outline
  • Evaluate: Is the flow logical? Is the complexity appropriate?
  • For each slide, consider: What would you need to add or modify?
  • Pick one crucial slide to develop in detail together
  • Explain why certain approaches work better for your students
  • Combine the results to build out the full deck

Final check:

  • Verify factual accuracy
  • Note where images or citations are needed
  • Document how AI contributed to the deck

Option 2: Study/Revision Guide

Setting up the task:

  • Reference the lecture topic you just worked on
  • Describe how your students typically study
  • Explain what kinds of study aids have worked well (or poorly) in the past
  • Indicate whether this is for independent study or guided review

Creating and refining:

  • Work with AI to identify key concepts students must master
  • Develop self-check questions at varying difficulty levels
  • Ask AI to anticipate common misconceptions
  • Create connections to other course topics
  • Evaluate whether the guide truly helps students learn independently

Final check:

  • Ensure answer keys are accurate
  • Verify alignment with your assessments
  • Check accessibility and clarity
  • Check for citations needed

Option 3: Interactive In-Class Exercise

Setting up the task:

  • Describe your classroom setup and typical class size
  • Explain how much time you have for the activity
  • Share what kinds of interactions work well with your students
  • Indicate learning goals for this specific exercise

Creating and refining:

  • Collaborate on an activity that reinforces your topic
  • Think through logistics: How will students form groups? Share results?
  • Ask AI to help anticipate different student responses
  • Develop clear instructions and timing
  • Create facilitation notes for yourself
  • Consider: What if the activity goes too fast? Too slow?

Final check:

  • Test instructions for clarity
  • Consider accessibility and different learning styles
  • Plan for contingencies

Option 4: Knowledge Check Quiz

Setting up the task:

  • Reference your learning objectives
  • Explain what level of understanding you're assessing
  • Discuss your approach to academic integrity
  • Indicate whether this is formative or summative assessment

Creating and refining:

  • Develop 5-10 questions of varying difficulty
  • Mix question types (multiple choice, short answer, application)
  • For each question, connect it to specific objectives
  • Ask AI to help write clear question stems and plausible distractors
  • Create detailed explanations for answers (why right answers are right, wrong are wrong)

Final check:

  • Verify all answers are correct
  • Check for unintended bias or confusion
  • Ensure appropriate challenge level
  • Consider how students might misinterpret questions

Lesson reflection

  • How did having established context affect the quality of materials generated?
  • How did these materials build on and reference each other?

What's next

You've now experienced the full cycle of AI Fluency in teaching—from establishing your pedagogical context to creating coherent learning materials. In the next lesson, you'll have an opportunity to take a short quiz and earn a completion badge.

Ready to deepen your expertise? If you haven't already, take our comprehensive AI Fluency: Framework & Foundations course for extended practice with the 4Ds across all contexts. When you complete it, you'll earn a completion badge to showcase your AI fluency skills to colleagues and administrators.

Finally, if you're curious about bringing AI Fluency to your students, check out our Teaching AI Fluency course.